# settings.json examples

Example `settings.json` files and fragments (permissions, environment, hook registration, model and tool preferences), one folder per example, each with a README based on [`_template/README.md`](../../_template/README.md) explaining the choices.

See the [Claude Code settings documentation](https://docs.claude.com/en/docs/claude-code/settings) for the full reference.
